# Road trip planner (Claude Managed Agents + Next.js)

A Next.js chat built directly on a Managed Agent session: no chat framework,
the event log is the app state. Teaches session event streaming
(`event_deltas`), vault credential `injection_location`, per-session
`agent_with_overrides`, and `multiagent` coordinator rosters. The planner
calls the National Park Service and Windy APIs with keys it never holds,
then hands its draft to a second agent for a quick critique. That second
agent is an Opus reviewer running as a session thread.

## When the user asks to set this up, run it, or debug it

1. **Invoke `/claude-api` first.** It loads the Managed Agents API reference
   (agents, environments, sessions, events, vaults, credentials, webhooks).
   Use it as the source of truth for any SDK call you write or edit here.
   Don't guess field names.
2. **Read [`./skill.md`](./skill.md)** and walk the user through it in order.
   It has the key signups, the provisioning step, a pointer to the four
   README steps, and the debugging table.
3. The files worth reading before changing anything are
   `src/lib/use-managed-agent-session.ts` (the client runtime: one EventSource, the
   SDK accumulator, the re-sync-on-connect habit), `agents/setup.sh` (where
   each credential's `injection_location` is set), and
   `agents/roadtrip-planner.md` (the planner prompt and the `multiagent`
   roster, which names `agents/plan-reviewer.md` by path). `src/lib/transcript.ts` is the one fold both first
   paint and live streaming render through. `src/lib/client.ts` holds
   `ownedSession()`, the check every route runs on the session cookie.

Provisioning is `./agents/setup.sh` (ant 2.0 or later, `jq`): it runs
`ant apply --yes agents environments vaults`, which creates the environment,
vault, reviewer, and planner from those directories and records their IDs in
`claude-lock.json` (read by `src/lib/resources.ts`), then adds the two vendor
keys to the vault as credentials, skipping any the vault already holds. On
re-runs apply publishes file edits onto the same resources. If it prints
`refusing to apply`, a resource was changed or archived in the Console: show
the user the reason before reaching for `--force`. A new resource is one more
file in `agents/`, `environments/`, `vaults/`, or `memory_stores/` (add that
directory to the apply line), one more getter in `src/lib/resources.ts`, and
one more `archive` line in `agents/teardown.sh`.

## Invariants to preserve when editing

- The stream is a tail, not a replay, and previews are never persisted: every
  EventSource (re)connect re-fetches the event log (via `/api/session`)
  before trusting the tail. Do not "optimize" that fetch away. It is the
  entire resume story.
- Previews are speculative. The accumulator's snapshot retires when the
  buffered `agent.message` with the same id lands in the log, an orphan
  `event_delta` (attached mid-generation) is dropped, and an errored
  `span.model_request_end` discards the open snapshot.
- One fold (`transcript.ts`) renders both history and live state. If a new
  event type should render, it goes in the fold, not in a second mapping.
- Every route that takes the session cookie goes through `ownedSession()`
  before any other API call, and refuses when it returns null. The cookie is
  browser input and the server's credentials can see every session in the
  workspace. A new route that touches a session uses it too.
- `src/proxy.ts` gates every `/api/*` route: `Host` must be loopback or in
  `ALLOWED_HOSTS`, and `Origin` must match `Host`. The routes spend the
  server's credentials with no login, so a new route goes under `/api/` to
  stay behind it.
- The `model` override is checked against `src/lib/models.ts` on the server.
  The picker and the check share that one list.
- `web_search` and `web_fetch` stay disabled on the agent. With them on, the
  model answers from the open web and the vault demo proves nothing.
- The reviewer stays tool-free: its toolset is deny-by-default
  (`default_config: {enabled: false}`), and the prompt says the same. The
  review must come from the draft alone. A poisoned draft must have no tool
  to reach, and the rail must not fill with a second agent's curls.
- The handoff is prompt-triggered. The planner's "Review step" prompt
  section decides when to message the reviewer. The user never asks and the
  app sends nothing. Weaken that section and step 4 silently disappears.
- The environment's `allowed_hosts` and each credential's `allowed_hosts`
  both list the vendor host, as exact hosts with no wildcards. Drop either
  and the calls fail differently.
- The header's model picker shows `session.agent.model` from the API
  response, never client state. An override must be visible as the resolved
  snapshot or the demo proves nothing.
- Secrets reach the vault through the heredocs in `agents/setup.sh` and
  nowhere else. Never write a vendor key into a YAML or agent file (`ant
  apply` sends those whole) or pass one as a CLI flag.
- No database. If a change needs one, it does not belong in this quickstart.
