# Road trip planner: stream sessions, scope vault credentials, override models, and review plans agent-to-agent

A Next.js chat built directly on a [Claude Managed Agent](https://platform.claude.com/docs/en/managed-agents/overview) [session](https://platform.claude.com/docs/en/managed-agents/sessions). There is no chat framework and no database: the session's event log is the message list, the live tokens are its SSE tail, and the only server code in the streaming path is a thin proxy that keeps the API key out of the browser. The agent plans road trips around any US national park. You'll see four API features on one screen:

1. **Stream the turn live.** `event_deltas[]=...` on [`GET /v1/sessions/{id}/events/stream`](https://platform.claude.com/docs/en/managed-agents/events-and-streaming) interleaves previews with the buffered event log. `agent.message` previews carry the reply token by token, and `agent.thinking` previews fire the moment extended thinking starts. Tool calls, results, retries, and usage ride the same stream, so the UI renders the whole turn as it happens. Without previews the same chat is seconds of blank, then a paragraph.
2. **Inject [vault credentials](https://platform.claude.com/docs/en/managed-agents/vaults) at a specific request location.** The agent authenticates to two vendor APIs with keys it never holds. The National Park Service wants its key in a request header and Windy wants it inside the JSON body. The `injection_location` field on each credential controls where the placeholder may be swapped for the real value at egress.
3. **Override agent settings per session.** Every session is created with the `agent_with_overrides` selector. The model picker adds a `model` override to it, rerunning the same stored agent on a different model. One agent, no per-user copies, no new versions.
4. **Hand the draft to a second agent.** The planner is a `multiagent` coordinator with one roster entry: a reviewer agent running Opus. When it drafts an itinerary it spawns the reviewer as a session thread, messages it the draft, and waits for the critique. The whole exchange is ordinary session events (`session.thread_created`, `agent.thread_message_sent`, `agent.thread_message_received`) on the same stream the chat already renders, so you watch the two agents talk to each other.

```
browser ──▶ POST /api/chat ──▶ sessions.events.send(user.message)
   ▲
   │ one EventSource              GET /v1/sessions/{id}/events/stream
   └── GET /api/stream ◀──────────   ?event_deltas[]=agent.message
       (a thin SSE proxy)            &event_deltas[]=agent.thinking

   src/lib/use-managed-agent-session.ts: accumulate previews (SDK helper),
   append buffered events, fold the log into turns, render

sandbox ── curl -H "X-Api-Key: $NATIONAL_PARK_SERVICE_API_KEY" ──▶ egress ──▶ developer.nps.gov
           the env var is an opaque placeholder                    └─ swaps in the real key when the
                                                                      host and the location are allowed

planner ── agent.thread_message_sent (the draft) ──▶ reviewer thread (Opus, same session)
        ◀── agent.thread_message_received (the critique) ──┘
```

The session is the backend: the agent remembers the conversation, the transcript is `GET /v1/sessions/{id}/events`, and the browser holds one httpOnly cookie with the session id.

The new API calls, and where to read them:

- `event_deltas` on the session event stream: [`src/app/api/stream/route.ts`](./src/app/api/stream/route.ts), the SSE proxy
- the SDK's `accumulateManagedAgentsEvent` folding previews in the browser: [`src/lib/use-managed-agent-session.ts`](./src/lib/use-managed-agent-session.ts)
- the event log folded into renderable turns: [`src/lib/transcript.ts`](./src/lib/transcript.ts)
- `injection_location` provisioned on each credential: the two credential blocks in [`agents/setup.sh`](./agents/setup.sh)
- `injection_location` flipped on a live credential: one `ant` CLI call, step 2 below
- `agent_with_overrides` on session create: [`src/app/api/session/route.ts`](./src/app/api/session/route.ts)
- the `multiagent` coordinator roster on the planner agent: [`agents/roadtrip-planner.md`](./agents/roadtrip-planner.md)
- thread events folded into the rail and the chat: [`src/lib/transcript.ts`](./src/lib/transcript.ts)

## Quickstart

Needs Node 20 or later, the [`ant` CLI](https://platform.claude.com/docs/en/cli-sdks-libraries/cli/quickstart) 2.0 or later (`brew install anthropics/tap/ant`), `jq`, and Anthropic auth for an organization with Managed Agents access: `ant auth login` once, or an API key from [platform.claude.com](https://platform.claude.com/). It also needs two free vendor keys:

- A National Park Service API key, emailed instantly: <https://www.nps.gov/subjects/developer/get-started.htm>
- A Windy Point Forecast API key, free tier: <https://api.windy.com/point-forecast/docs>

```bash
cd managed-agents/roadtrip-planner
npm install
claude "walk me through setting this up"   # reads skill.md and drives the rest
```

Or by hand:

```bash
ant auth login            # or put ANTHROPIC_API_KEY in .env
cp .env.example .env      # fill in NATIONAL_PARK_SERVICE_API_KEY and WINDY_API_KEY
./agents/setup.sh         # `ant apply`: environment + vault + 2 agents; then the 2 credentials
npm run dev               # http://localhost:3000
```

`setup.sh` runs [`ant apply`](https://platform.claude.com/docs/en/cli-sdks-libraries/cli/apply) on four files: the planner in [`agents/roadtrip-planner.md`](./agents/roadtrip-planner.md) and the reviewer in [`agents/plan-reviewer.md`](./agents/plan-reviewer.md) (frontmatter is the configuration, prose is the system prompt), the environment in [`environments/roadtrip-planner.yaml`](./environments/roadtrip-planner.yaml), and the vault in [`vaults/roadtrip-planner.yaml`](./vaults/roadtrip-planner.yaml). The planner's roster names the reviewer's file, so `ant apply` creates the reviewer first and pins the planner to its version. It records every ID in `claude-lock.json`, which the app reads. The one thing it never touches is a secret, so `setup.sh` then puts the two vendor keys into the vault as credentials. To change either agent (model, prompt, tools), edit its file and re-run `./agents/setup.sh`: apply publishes a new version that new trips pick up. `./agents/teardown.sh` archives everything and removes `claude-lock.json`. This repository ignores that file, since every reader creates their own resources. In a project of your own, commit it.

Setup provisions each credential with the injection location its vendor documents, hardcoded in [`agents/setup.sh`](./agents/setup.sh):

| secret | host | injected in |
|---|---|---|
| `NATIONAL_PARK_SERVICE_API_KEY` | `developer.nps.gov` | header (`X-Api-Key`) |
| `WINDY_API_KEY` | `api.windy.com` | body (`"key": ...`) |

Same credential type, same vault, opposite `injection_location`. The model never sees either value.

## Before you deploy

This demo has no user accounts. The cookie ties one browser to one session and nothing more, so run it on localhost. Three things are in place, and all three need to stay if you fork it:

- **Every route checks that the session belongs to this app.** The cookie value comes from the browser and becomes an API path parameter, and the server's Anthropic credentials can see every session in the workspace. `ownedSession()` in [`src/lib/client.ts`](./src/lib/client.ts) only accepts an ID that resolves, was created on this quickstart's planner agent, and is still live. Stream, chat, and interrupt answer 403 to anything else, and `/api/session` starts a new trip instead of returning someone else's events. Keep that function in the path of anything that takes a session ID from a client.
- **Every `/api/*` request has to come from this app's own page.** A web page open in the same browser can POST to `localhost:3000` with no preflight, and a DNS rebinding page can make itself same-origin with it. Either one could create sessions on your Anthropic credentials. [`src/proxy.ts`](./src/proxy.ts) refuses a request whose `Host` is not loopback or listed in `ALLOWED_HOSTS`, whose `Origin` does not match `Host`, or that the browser marks `Sec-Fetch-Site: cross-site`. Set `ALLOWED_HOSTS` to the public hostname if you serve the app from one.
- **The `model` override is checked against the picker's list** ([`src/lib/models.ts`](./src/lib/models.ts)) before it reaches `sessions.create`, so a caller cannot run your agent on a model you did not offer.

Put real authentication in front of all four routes before exposing the app beyond your machine.

## Four things to do with it

Each one is a runnable step. Together they are the quickstart.

### 1. Ask for a trip

"Plan a 5 day road trip split between Zion and Bryce Canyon for the first week of October." The agent resolves the parks first (`/parks?q=...`), then plans from what the APIs return. The status line flips to "thinking..." the moment the model starts reasoning: that is the `agent.thinking` preview, where the buffered event only lands when thinking ends. The reply renders as the model writes it. The right rail shows each `curl` the agent runs in its sandbox (it budgets itself to five per question), each against an allowed host, each authenticated with a key it cannot read. Any park works: swap in Acadia, Yellowstone, Joshua Tree.

### 2. Flip one field and watch a vendor reject the placeholder

Update the live credential with the `ant` CLI. It uses the same credentials `./agents/setup.sh` did. The vault's ID is in `claude-lock.json`, and the vault lists its credentials:

```bash
vault=$(jq -r '.resources["./vaults/roadtrip-planner.yaml"].id' claude-lock.json)
nps=$(ant beta:vaults:credentials list --vault-id "$vault" --format jsonl | jq -r 'select(.auth.secret_name == "NATIONAL_PARK_SERVICE_API_KEY").id')
ant beta:vaults:credentials update \
  --vault-id "$vault" \
  --credential-id "$nps" \
  --auth '{type: environment_variable, injection_location: {header: false, body: true}}'
```

The National Park Service only accepts its key in a header, and header injection is now off for that credential. Nothing substitutes the placeholder, the next NPS call carries it literally, and NPS rejects it. Ask "is anything closed at the park right now" and watch the 4xx land in the tool rail: the agent shows the status and body, retries the documented header location once, then says plainly that NPS is rejecting its key while it keeps planning with the weather API. Heal it by setting the credential back to the location its vendor documents:

```bash
ant beta:vaults:credentials update \
  --vault-id "$vault" \
  --credential-id "$nps" \
  --auth '{type: environment_variable, injection_location: {header: true, body: false}}'
```

One field, no secret rotation, no redeploy, visible consequence. The same flip works the other way on the Windy credential (`secret_name == "WINDY_API_KEY"`, with the two booleans inverted), because Windy only documents body auth.

### 3. Run the same agent on a different model

Pick another model in the header. A new trip starts with a `model` override on the selector every session already uses:

```ts
client.beta.sessions.create({
  agent: { type: "agent_with_overrides", id: agentId, model: "claude-opus-5" },
  // ...
});
```

The override replaces the stored agent's model for this session only. The header shows the model from the session's resolved `agent` snapshot (`session.agent.model`), so what you read is what the API resolved, not what the client asked for. The stored agent never changes: no copy, no new version, and "New trip" returns to its configured model. `system`, `tools`, `mcp_servers`, and `skills` are overridable the same way.

### 4. Watch the planner get its plan reviewed

Ask for a full multi-day itinerary (step 1's Zion and Bryce prompt works). After the draft is written, the status line flips to "waiting on Plan reviewer...": the planner spawned its roster agent as a session thread and messaged it the draft. The reviewer is a second stored agent. The planner's roster names its file, and `ant apply` turns that path into the reviewer's ID and version, creating the reviewer first:

```markdown
# agents/plan-reviewer.md
---
name: Plan reviewer
model: claude-opus-5
tools:
  - type: agent_toolset_20260401
    default_config:
      enabled: false
---
You review road trip itineraries drafted by another agent. ...

# agents/roadtrip-planner.md
---
name: Road trip planner
model: claude-sonnet-5
multiagent:
  type: coordinator
  agents:
    - ./plan-reviewer.md    # ant apply sends {type: agent, id, version}
---
```

Nobody asks for the review. The roster grants the capability, and the planner's own system prompt decides when to use it: a new day-by-day itinerary gets reviewed, a quick factual answer does not. The send is not a tool call and not an app request. The only trace is the thread events themselves.

Two models in one session: the planner drafts on Sonnet, the gut-check runs on Opus. The reviewer's toolset is deny-by-default, which is both a security boundary (a poisoned draft has no tool to reach) and what keeps the review fast: it judges the draft text alone. Its reply still routes back, because agent-to-agent messaging is platform machinery, not a tool.

The exchange renders in two places, fed by the same events. In the chat, two chips: "to Plan reviewer" (the draft going out) and "from Plan reviewer" (the critique coming back). In the rail: `session.thread_created`, then both `agent.thread_message_*` events with their full text, then the thread's status events as it goes idle. The planner's final reply ends with a "Reviewer flagged" line when the critique raised something it could not verify from the APIs.

The review costs one extra agent and zero plumbing: no queue, no webhook, no second session. The thread lives inside the session, its lifecycle events cross-post to the stream the page already holds open, and the agent-to-agent messages are persisted events, so the exchange survives a reload like everything else.

## The client

A Managed Agents session already is a resumable chat backend, so the client is three pieces, all in [`src/lib/use-managed-agent-session.ts`](./src/lib/use-managed-agent-session.ts) and [`src/lib/transcript.ts`](./src/lib/transcript.ts):

- **One EventSource** on `/api/stream`, a thin proxy of the session's SSE tail. The browser owns reconnect, and every connect re-fetches the event log first: the stream is a tail, not a replay, and previews are never persisted. That habit is the whole resume story: reload mid-answer and the page renders what streaming rendered.
- **The SDK's `accumulateManagedAgentsEvent`**, run in the browser, folds `event_start` / `event_delta` previews into one growing `agent.message` snapshot. Previews are speculative: the buffered event with the same id retires the snapshot, and because the ids match, the rendered part does not jump. A delta for a preview the client never saw open (it attached mid-generation) is dropped, and the buffered event delivers the whole thing. An errored model request never produces its buffered event, so its terminal `span.model_request_end` drops the snapshot instead.
- **One fold** from the event array to renderable turns. The same fold runs over hydrated history and the live array, so a reload renders what streaming rendered, turn stats included.

Everything else on the stream is a status signal: thinking starts drive the activity line, `span.model_request_*` drive the working state and token stats, `agent.thread_message_sent` flips the activity line to "waiting on Plan reviewer..." until the reply lands, and `session.error` distinguishes a retry in progress from a dead turn. Stop is a real API verb: the button POSTs `user.interrupt`, the agent winds down, and the `session.status_idle` that follows flips the UI back to ready.

<details>
<summary><strong>Caveats</strong></summary>

- `injection_location` has two flags: `header` and `body`. There is no query-string option, so a key in `?api_key=...` is never substituted. APIs that only accept query-param auth can't use environment variable credentials, and if the agent falls back to NPS's `?api_key=` form the request carries the placeholder.
- Two allowlists must agree. The [environment](https://platform.claude.com/docs/en/managed-agents/environments)'s `networking.allowed_hosts` controls what the sandbox can reach at all, and the credential's `networking.allowed_hosts` controls where its secret may be substituted. A host missing from the first never connects, and a host missing from the second gets the placeholder. Both list exact hosts. A wildcard on the credential would let the real key be substituted on a host you did not mean.
- Streaming previews cover `agent.message` (text deltas) and `agent.thinking` (start only) on the session's primary thread. Tool calls and subagent threads arrive as buffered events, so the reviewer's critique lands whole, not token by token.
- The roster is flat: 1 to 20 entries, and a roster agent cannot have a roster of its own (depth limit 1). The model picker overrides the planner only. The reviewer thread always runs the reviewer agent's stored model.
- Vaults and the model both attach at `sessions.create`. You can update a credential in a vault a running session already holds, but a different vault or a different model means a new session, which is why the picker starts a new trip.
- `./agents/setup.sh` creates the two credentials once. Re-running it applies edits to the vault, environment, and both agents from their files, but leaves live credentials alone so a flip from step 2 survives. To rotate a vendor key, update the credential's `secret_value` with `ant beta:vaults:credentials update`, or run `./agents/teardown.sh` and set up again.

</details>

## Files

| | |
|---|---|
| `agents/roadtrip-planner.md`, `agents/plan-reviewer.md` | The planner (with its roster) and the reviewer, as files for `ant apply` |
| `environments/roadtrip-planner.yaml`, `vaults/roadtrip-planner.yaml` | The sandbox and the vault container, as files for `ant apply` |
| `agents/setup.sh` | `ant apply` for the four resources, then the two credentials. Creates on the first run, updates in place after |
| `agents/teardown.sh` | Archive sessions and everything in `claude-lock.json`, then remove it |
| `src/lib/resources.ts` | Reads the planner, environment, and vault IDs from `claude-lock.json` |
| `src/lib/client.ts` | The shared SDK client, the session cookie name, and `ownedSession()` |
| `src/lib/models.ts` | The models the picker offers and `/api/session` accepts |
| `src/lib/use-managed-agent-session.ts` | The client runtime: one EventSource, the SDK accumulator, send/stop |
| `src/lib/transcript.ts` | The event log folded into renderable turns |
| `src/proxy.ts` | The gate on every `/api/*` route: loopback or `ALLOWED_HOSTS`, and same-origin only |
| `src/app/api/session/route.ts` | Create or resume the session behind the cookie, return the event log |
| `src/app/api/stream/route.ts` | SSE proxy of the session tail (the API key stays server-side) |
| `src/app/api/chat/route.ts` | Send one `user.message` |
| `src/app/api/interrupt/route.ts` | Send `user.interrupt` (the stop button) |
| `src/app/page.tsx` | The chat, the model picker, the tool rail |
| `skill.md` | Setup walkthrough and debugging table |

Requires `@anthropic-ai/sdk` ≥ 1.0.0.
