# Setup walkthrough

Work top to bottom. Every step has a verification before the next one starts.

## 1. Keys

| key | where | notes |
|---|---|---|
| Anthropic auth | `ant auth login`, or an API key from <https://platform.claude.com/> | the CLI and the app share the login. With a key, uncomment `ANTHROPIC_API_KEY` in `.env`. The org needs Managed Agents access |
| `NATIONAL_PARK_SERVICE_API_KEY` | <https://www.nps.gov/subjects/developer/get-started.htm> | free, emailed instantly |
| `WINDY_API_KEY` | <https://api.windy.com/point-forecast/docs> | free tier, point-forecast product |

```bash
cp .env.example .env   # then fill in the two vendor keys
```

Verify the vendor keys from your own machine before involving the sandbox:

```bash
set -a; . ./.env; set +a
curl -sS "https://developer.nps.gov/api/v1/alerts?parkCode=acad&limit=1" -H "X-Api-Key: $NATIONAL_PARK_SERVICE_API_KEY" | head -c 300
curl -sS -X POST "https://api.windy.com/api/point-forecast/v2" \
  -H "Content-Type: application/json" \
  -d '{"lat":44.35,"lon":-68.21,"model":"gfs","parameters":["temp"],"levels":["surface"],"key":"'"$WINDY_API_KEY"'"}' | head -c 300
```

Both return JSON. A 403 here is a key problem, not a quickstart problem.

## 2. Provision

```bash
npm install
./agents/setup.sh
```

`ant apply` (which setup runs with `--yes`; needs `ant` 2.0 or later and `jq`) creates the environment (networking limited to `developer.nps.gov` and `api.windy.com`), the vault, the reviewer agent (Opus, review-only prompt), and the planner agent (bash on, `web_search`/`web_fetch` off, a `multiagent` coordinator roster naming the reviewer's file), and records their IDs in `claude-lock.json`. Then setup adds two `environment_variable` credentials to the vault with the `injection_location` each vendor documents hardcoded (NPS: header, Windy: body).

`ant apply` records each resource in the lockfile as soon as it exists, so a run that fails partway picks up where it stopped. Re-running after a full run applies edits to the vault, environment, and both agents from their files. An agent update is a new version that new trips pick up, and a reviewer update also re-pins the planner's roster. The two credentials are created once and then left alone, so a flip from README step 2 survives a re-run.

Verify: `claude-lock.json` lists four resources, and `ant beta:agents retrieve --agent-id "$(jq -r '.resources["./agents/roadtrip-planner.md"].id' claude-lock.json)" --transform multiagent` shows the reviewer's ID and version in the roster.

## 3. Run

```bash
npm run dev
```

Open <http://localhost:3000>. The page creates one session per browser on load (cookie `roadtrip_planner_session_id`), so the sandbox is warm before the first question. Then do the four steps in [README.md](./README.md#four-things-to-do-with-it), in order. Step 2 is the vault story and it only lands after a real conversation exists. Step 3 is the `agent_with_overrides` model picker. Step 4 is the multi-agent review: it needs a full itinerary ask, not a one-fact question.

## Gotchas

### The cookie is input, so every route checks it

The session ID in the cookie goes straight into an API path, and the server's Anthropic credentials can read every session in the workspace. `ownedSession()` in `src/lib/client.ts` is why a pasted ID from another app gets a 403: the session has to resolve, belong to the planner agent in `claude-lock.json`, and still be live. The reviewer's agent ID is never accepted. Its threads live inside the planner's sessions and are not addressable from the browser.

### The IDs live in `claude-lock.json`, not `.env`

The app reads the planner, environment, and vault IDs from `claude-lock.json` (`src/lib/resources.ts`), which `ant apply` writes beside `package.json` when setup runs it from this directory. `CLAUDE_AGENT_ID` and friends in `.env`, `.env.local`, or your shell count only where the lockfile has no entry, so IDs left over from an older copy of this app cannot point it at archived resources. Delete them anyway to avoid confusion. Setup refuses a vendor key with quotes or spaces in it, because the key is interpolated into a YAML body.

## Debugging

| symptom | cause | fix |
|---|---|---|
| `./agents/setup.sh` 404s on `/v1/environments` or `/v1/vaults` | org not enrolled in Managed Agents | request access, or switch orgs |
| `./agents/setup.sh` stops with 409 on the environment | environment names are unique per workspace and `quickstart-roadtrip-planner-env` already exists there (an earlier run of this quickstart's old setup, usually); `ant apply` can't adopt it | change `name` in `environments/roadtrip-planner.yaml` and re-run, or archive the old environment in the Console first |
| `tsc` rejects `event_deltas`, `injection_location`, or the `lib/sessions/accumulate` import | installed SDK predates the 2026-07-01 Managed Agents update | upgrade `@anthropic-ai/sdk` |
| replies arrive whole, no token-by-token rendering | the org's streaming gate is closed (`event_deltas` is silently ignored when ungated), or an older SDK's stream parser drops the `event_start` / `event_delta` events it does not recognize | confirm the org is enrolled in the update, and upgrade `@anthropic-ai/sdk` |
| picking a model 400s with "Agent must be a non-empty Agent ID or agent_reference" (or the older "Extra inputs are not permitted") | the org's gate for `agent_with_overrides` is not open yet (a closed gate rejects the selector as an unknown agent shape) | use the default model until the org is enrolled in the update |
| picking a model 400s with `model must be one of: ...` | the request named a model that is not in `src/lib/models.ts` | add it to that list. The picker and the server check share it |
| picking a model 400s with `agent_field_not_overridable` | the selector carried a key that is not overridable (the gate is open, and only `model`, `system`, `tools`, `mcp_servers`, `skills` may be overridden) | only happens if you edited the `sessions.create` call in `src/app/api/session/route.ts`: remove the extra key |
| boot screen says `No agent ID` (or environment, vault) | no `claude-lock.json` beside `package.json`: setup has not run here, or its `ant apply` stopped partway | run `./agents/setup.sh` and read its output, restart `npm run dev` |
| `./agents/setup.sh` prints `refusing to apply` | a resource in `claude-lock.json` was changed, archived, or deleted in the Console | the plan says which and why; `ant apply --force agents environments vaults` overwrites the edit or creates a replacement, then re-run setup |
| the stream, chat, or stop button answers 403 | the cookie names a session this app's planner did not create, or one that was archived | reload. `/api/session` issues a fresh one |
| events arrive only in end-of-turn bursts | a proxy is buffering the SSE response | use `next dev` directly on localhost first |
| the rail shows `session.error` `model_overloaded_error`, then the turn ends with no reply | the API was overloaded and the session's retries ran out | send the message again, or pick another model for the next trip |
| answer cites no tool calls | the agent answered from priors | the prompt demands API evidence per claim. If you weakened it, restore `agents/roadtrip-planner.md` and re-run `./agents/setup.sh` |
| itinerary arrives with no review handoff (no thread events in the rail) | the question was small enough that the prompt's "skip the review" branch applied, or the planner's roster is empty | ask for a full multi-day itinerary. Check the roster with the `ant beta:agents retrieve` call in step 2 |
| `./agents/setup.sh` 400s creating the planner, naming `multiagent` | the org is not enrolled in the Managed Agents update that ships coordinator rosters | delete the `multiagent` block in `agents/roadtrip-planner.md` for a single-agent copy until the org is enrolled |
| every NPS call 403s with header injection on | the National Park Service key itself is bad | re-run the step 1 curl from your machine |
| `session.error` `credential_host_unreachable_error` | the credential allows a host the environment's networking does not | both `allowed_hosts` lists must name the vendor host |
| the chat resets to an empty trip after a teardown | the cookie pointed at an archived session, so a fresh one was created | expected: archived sessions cannot take another message |

## Reset

```bash
./agents/teardown.sh   # archive sessions, both agents, the vault with its credentials, the environment, then remove claude-lock.json
./agents/setup.sh      # provision a fresh copy
```

Teardown interrupts a session that is still running, waits up to 20 seconds for it to go idle, and archives it. It is safe to re-run: an entry stays in `claude-lock.json` only while its archive keeps failing. If a session will not archive, the planner's entry stays too, because listing by that ID is how the next run finds the session. IDs an earlier version of this quickstart left in `.env` are archived and removed too.
